# rust-analyzer-lsp

Rust language server for Claude Code, providing code intelligence and analysis.

## Supported Extensions
`.rs`

## Installation

### Via rustup (recommended)
```bash
rustup component add rust-analyzer
```

### Via Homebrew (macOS)
```bash
brew install rust-analyzer
```

### Via package manager (Linux)
```bash
# Ubuntu/Debian
sudo apt install rust-analyzer

# Arch Linux
sudo pacman -S rust-analyzer
```

### Manual download
Download pre-built binaries from the [releases page](https://github.com/rust-lang/rust-analyzer/releases).

## More Information
- [rust-analyzer Website](https://rust-analyzer.github.io/)
- [GitHub Repository](https://github.com/rust-lang/rust-analyzer)
